# SYNTHETIC SAMPLE — NOT A REAL PATIENT

PULMONARY CONSULT NOTE

Patient: [SAMPLE, Synthetic]   MRN: 000-SAMPLE   DOB: [REDACTED]
Date of Service: 2024-03-14
Referring: Dr. K. Alvarez, Internal Medicine

REASON FOR CONSULT
Progressive exertional dyspnea, known COPD.

HPI
67-year-old with longstanding COPD, GOLD stage unclear from outside records,
presenting with 3 months of worsening dyspnea on exertion now at <1 block.
Denies chest pain. Denies hemoptysis. Reports chronic productive morning cough,
unchanged. No fever. On 2L home O2 since mid-2022 per patient. Mother with
emphysema. 40 pack-year history; quit 2019.

PMH
COPD. HTN. Prior DVT (2015, completed anticoagulation).

MEDICATIONS
Tiotropium 18 mcg daily. Albuterol HFA prn. Lisinopril 20 mg daily.

PFT (performed today, 2024-03-14)
                  Pre-BD     Post-BD    %Pred (post)
FEV1 (L)          1.08       1.21       47
FVC (L)           2.55       2.64       72
FEV1/FVC                     0.46
DLCO not performed — patient unable to tolerate.
Significant bronchodilator response: no (ΔFEV1 12%, <200 mL absolute — borderline).

INTERPRETATION
Severe obstructive ventilatory defect without significant bronchodilator
response. Pattern consistent with COPD.

ASSESSMENT / PLAN
1. COPD with acute exacerbation (J44.1) — severe obstruction on today's PFT.
   - Add LABA/ICS (budesonide-formoterol).
   - Continue home O2 2L.
   - Monitor for pneumonia given ICS start; return if fever or purulent sputum.
   - Pulm rehab referral.
2. Rule out alpha-1 antitrypsin deficiency — send level.
3. HTN — continue current; no changes.

Electronically signed: Dr. R. Ng, Pulmonary
