---
name: verify
description: Drive the contracts engine's runtime surface (the stdio MCP server) to verify changes end-to-end. Scoped to public-plugins/plugins/healthcare/skills/contracts/ and ../../servers/documents/.
---

# Verifying contracts-engine changes

The engine is the MCP server at `../../servers/documents/src/index.mjs` — plain runnable `.mjs`, no build step; the source IS the shipped artifact. Most changes are drivable without a full /contracts session by speaking JSON-RPC to the server over stdio.

- Typecheck: `cd ../../servers/documents && bun run check` (tsc over the .mjs via checkJs). There is no bundle; edits to src are live immediately.
- Data: `~/.claude/data/healthcare/documents/data.sqlite` — the dir is the *server's* name (`documents`), not the skill's (`contracts`); shared across checkouts; safe to delete — schema v-check tells users to do the same. For throwaway runs point `CLAUDE_HEALTHCARE_DATA` at a scratch PARENT dir (the server appends `documents/`) — never drive tests against the live db. Corpus names live in `corpus_documents.corpus`; query before assuming.
- CLI mode: `node ../../servers/documents/src/index.mjs <tool> '<json-args>'` runs one tool call without MCP — result JSON on stdout, exit 1 + stderr on error. Bare invocation is MCP stdio.
- Schema changes: views and triggers are dropped/recreated on every open, so editing one reaches existing databases for free. Dropping a *column* is breaking — it needs a `SCHEMA_VERSION` bump and forces every user to delete their db. Verify either kind by opening the real db read-only afterwards and checking `PRAGMA user_version` did not move.
- **Concurrency changes need racing, not single runs**: spawn ≥16 servers with `&` under `/bin/bash` (zsh backgrounding under the CC sandbox emits bogus `nice(5)` failures), fresh AND warm db, ≥60 trials each. Desktop-side repro evidence: `~/Library/Logs/Claude/main.log`, grep `LocalMcpServerManager`.
- **Tool schemas must be JSON Schema draft 2020-12.** The API validates them when an *agent* spawns, so a bad schema shows up as "agent terminated early: input_schema is invalid" — never as a server error, and never in a plain tools/list. Two zod idioms silently emit draft-07: `z.tuple([...])` (array-form `items` → use `z.array().length(n)`) and `z.union([...])`/`.nullish()` on primitives (`type: [...]` → use `.optional()` or one type). `servers/documents/test/schema.test.ts` guards this; run `bun test` after touching any tool's inputSchema, and spawn a real agent (`claude --plugin-dir <plugin> -p "spawn subagent_type 'healthcare:documents-reader-cli' …" --allowedTools Agent`) after changing agent tool lists.
- MCP smoke: pipe `initialize` → `notifications/initialized` → `tools/list` / `tools/call` lines into `node ../../servers/documents/src/index.mjs` and read the JSON-RPC replies. A sequential client (write line, read reply) avoids out-of-order confusion. Core chain worth driving after engine changes: `corpus_prepare` (temp dir with a .txt) → `write runs/briefs` → `find` with `cites: [{doc_id, lines, has}]` (expect one citation per cite, `kind:"exact"`) AND a bogus `has` (expect the row rejected, batch intact) → `coverage`. The CLI takes `<tool> -` with JSON on stdin, which is how workers send document text without shell escaping.
- **Sweep** is `sweep.mjs` (no agent loop, one toolless extraction per doc — verify it with `--limit 2` against a scratch `CLAUDE_HEALTHCARE_DATA` db; also pass `--groups` with one 2-doc family JSON and expect `family:<label>` workers in shard_coverage); reader agents handle only the rescue pass and no-CLI surfaces, as plain parallel Agent calls in one message (10-wide, `getMaxToolUseConcurrency`). To check parallelism after a real run: `sql "SELECT worker, min(created_at), max(created_at) FROM findings WHERE run_id='<id>' GROUP BY worker"` — the windows should overlap, not chain end-to-start.
- SKILL.md / agents/documents-reader-*.md prose changes: no cheap harness — check internal consistency (tool names match the server's `tools/list`, referenced file paths exist) and, for protocol changes, drive at least the mechanical tool calls the prose mandates exactly as written.
