# State Medicaid policy scrape — checklist

One row per state. The loop picks the first `[ ]`, discovers the index URL, scrapes policy-PDF
links in Chrome, writes `<state>.json` (the fetch-reference source entry), and flips to `[x]`.

| | State | Index URL (discovered) | PDFs | Notes |
|---|---|---|---:|---|
| [x] | NY | https://www.health.ny.gov/guidance/ohip/medicaid/index.htm | ~60 | curl 403s; ~2,500 pp |
| [x] | TX | https://www.tmhp.com/resources/provider-manuals/tmppm | 15 | TMPPM monthly per-chapter PDFs; curl works, no login |
| [x] | CA | https://mcweb.apps.prd.cammis.medi-cal.ca.gov/publications | 16 | Medi-Cal manuals: 26 communities, per-section PDFs at /file/manual?fn=<slug>.pdf; curl 403s; pharmacy carved to Medi-Cal Rx |
| [x] | FL | https://ahca.myflorida.com/medicaid/rules/adopted-rules-service-specific-policies.html | 17 | AHCA 59G-4 coverage policies; ~80 per-service PDFs, curl works, no login |
| [x] | OH | https://medicaid.ohio.gov/resources-for-providers/billing | 15 | No single manual — policy = OAC 5160-xx chapters (HTML) + ODM billing-guideline PDFs; static/* paths need browser |
| [x] | PA | https://www.pa.gov/agencies/dhs/resources/for-providers/promise/promise-provider-handbooks-guides | 13 | PROMISe handbooks + per-provider-type billing-guide PDFs; index link-list broken on new pa.gov AEM, PDFs found via site: search; curl 200, no login |
| [x] | IL | https://hfs.illinois.gov/medicalproviders/handbooks/chapter200.html | 14 | HFS Chapter-200 per-specialty handbook PDFs (A-200..T-200); curl works, no login; HCBS waivers not on this index |
| [x] | GA | https://www.mmis.georgia.gov/portal/PubAccess.Provider%20Information/Provider%20Manuals/tabId/17/Default.aspx | 17 | GAMMIS DNN portal; ~70 Part II manuals behind category-select + per-row __doPostBack download (no static URLs) — browser-only |
| [x] | NC | https://medicaid.ncdhhs.gov/providers/program-specific-clinical-coverage-policies | 16 | ~150 numbered Clinical Coverage Policies; direct /download PDFs, curl works, no login |
| [x] | MI | https://www.michigan.gov/mdhhs/doing-business/providers/providers/medicaid/policyforms/medicaid-provider-manual | 1 | MDHHS single monolithic PDF (~23 MB, quarterly); no per-chapter URLs — chapters are internal bookmarks; curl works |
| [x] | NJ | https://www.njmmis.com/documentDownload.aspx?fileType=19C807B2-D8D9-4711-BBEE-2C28B6E81BDF | 15 | NJMMIS Billing Supplements — ASP.NET dropdown postback (28 provider types), PDFs at ?document=<file>.pdf; curl works. True manuals = N.J.A.C. 10:49+ on LexisNexis (HTML only) |
| [x] | VA | https://vamedicaid.dmas.virginia.gov/manuals/provider-manuals-library | 18 | DMAS MES library — 22 per-service manuals, each Ch I–VI PDFs (Ch I/III shared); curl works, no login; PDF URLs embed revision dates |
| [x] | WA | https://www.hca.wa.gov/billers-providers-partners/prior-authorization-claims-and-billing/provider-billing-guides-and-fee-schedules | 14 | HCA Apple Health billing guides — single accordion index, 176 dated *-bg-*.pdf inline; curl 200, no login. NEMT brokered, HCBS/personal-care under DSHS not HCA |
| [x] | AZ | https://www.azahcccs.gov/PlansProviders/RatesAndBilling/FFS/providermanual.html | 14 | AHCCCS FFS Provider Billing Manual — 29 per-chapter PDFs, curl works, no login; no standalone lab chapter; AMPM is the coverage-policy companion |
| [x] | MA | https://www.mass.gov/lists/masshealth-provider-manuals | 18 | MassHealth Provider Manual Series — ~50 type-specific manuals; Subch 4 (130 CMR regs) + Subch 6 (codes) per type; each doc is a PDF+DOCX pair with inconsistent -N suffixes; curl 200, no login |
| [x] | TN | https://www.tn.gov/tenncare/policy-guidelines/policies.html | 17 | TennCare fully managed-care — ~47 short policy PDFs (curl 200); Rules ch.1200-13 on tnsosfiles (S3, 403); 4 legacy TCMIS manuals behind ASP dropdown |
| [x] | IN | https://www.in.gov/medicaid/providers/provider-references/bulletins-banner-pages-and-reference-modules/ihcp-provider-reference-modules/ | 16 | IHCP Provider Reference Modules — ~60 per-topic PDFs at /files/modules/<slug>.pdf; curl works, no login |
| [x] | MO | https://mydss.mo.gov/mhd/provider-manuals | 15 | MO HealthNet ~40 program manuals; /media/pdf/<slug> wrappers → dated DOCX (most) or PDF; curl 200, no login |
| [x] | MD | https://health.maryland.gov/mmcp/pages/provider-information.aspx | 16 | No manual hub — policy = COMAR 10.09.xx chapters (dsd.maryland.gov→regs.maryland.gov, per-section HTML) + scattered MDH manual/fee-schedule PDFs; curl 200, no login |
| [x] | WI | https://www.forwardhealth.wi.gov/WIPortal/Subsystem/KW/Display.aspx | 13 | ForwardHealth Online Handbook — portal app w/ AMA license click-through (no static index); per-section archival PDFs at /kw/pdf/<slug>.pdf curl 200, no login |
| [x] | CO | https://hcpf.colorado.gov/billing-manuals | 18 | HCPF per-provider-type billing manuals are HTML pages (~40 slugs), not PDFs; curl 403s site-wide — browser-only |
| [x] | MN | https://www.dhs.state.mn.us/main/idcplg?IdcService=GET_DYNAMIC_CONVERSION&RevisionSelectionMethod=LatestReleased&dDocName=ID_000094 | 15 | MHCP Provider Manual — HTML-only (Stellent ?dDocName=), ~55 sections, no PDFs; Radware bot-manager blocks curl → browser |
| [x] | SC | https://www.scdhhs.gov/providers/provider-manual-list | 11 | SCDHHS: 26 per-type manuals, stable PDFs at provider.scdhhs.gov/internet/pdf/manuals/<slug>/Manual.pdf; curl works, no login; no NEMT/Lab manual (brokered / inside Physicians) |
| [x] | AL | https://medicaid.alabama.gov/content/Gated/7.6.1G_Provider_Manuals.aspx | 16 | Quarterly per-chapter PDFs (Apr 2026); index .aspx has CPT/CDT click-through but chapter PDFs curl 200 direct; no ambulance/NET billing chapter — used Admin Code 560-X-18 |
| [x] | LA | https://www.lamedicaid.com/provweb1/Providermanuals/ProviderManuals.htm | 15 | lamedicaid.com (Gainwell) — ~40 chapters, one full-chapter PDF each at manuals/<CODE>/<CODE>.pdf; curl works, no login |
| [x] | KY | https://www.chfs.ky.gov/agencies/dms/provider/Pages/default.aspx | 18 | CHFS DMS hub — per-PT sub-pages → Provider Type Summary PDFs + 907 KAR regs (HTML); curl works, no login |
| [x] | OR | https://www.oregon.gov/oha/HSD/OHP/Pages/Policies.aspx | 14 | OHA HSD: policy = OAR Ch.410 divisions (HTML on secure.sos.state.or.us), no provider manual; curl works w/ UA; lab inside Div 130 Med-Surgical |
| [x] | OK | https://oklahoma.gov/ohca/policies-and-rules/xpolicy/medical-providers-fee-for-service.html | 15 | OHCA OAC 317 Ch.30 xpolicy tree — ~85 per-specialty HTML Parts + Provider Billing Manual PDF; curl 200, no login |
| [x] | CT | https://www.ctdssmap.com/CTPortal/Information/Publications | 17 | ctdssmap DNN portal: 12-chapter manual, Ch7/Ch8 per-provider-type via dropdown postback; PDFs at Get-Download-File?URI=Manuals/<slug>.pdf, curl 200, no login |
| [x] | UT | https://medicaid.utah.gov/utah-medicaid-official-publications/?folder=Documents/manuals/pdfs/Medicaid%20Provider%20Manuals/ | 15 | DHHS folder-browser; 27 per-service folders → one dated PDF each on medicaid-documents.dhhs.utah.gov; curl 200, no login; no standalone Lab manual |
| [x] | IA | https://hhs.iowa.gov/about/policy-manuals/medicaid-provider | 14 | Iowa HHS ~50 per-service chapter PDFs at /media/<id>/download?inline; curl 200, no login; NEMT brokered (no FFS manual) |
| [x] | NV | https://dhcfp.nv.gov/Resources/AdminSupport/Manuals/MSM/MSMHome/ | 14 | DHCFP MSM — ~45 numbered-chapter PDFs (dated revisions per chapter sub-page); curl 200, no login; dhcfp.nv.gov 301->nevadamedicaid.nv.gov |
| [x] | AR | https://humanservices.arkansas.gov/divisions-shared-services/medical-services/helpful-information-for-providers/manuals/ | 14 | AR DHS — ~62 provider types; per-program Section II DOCX at /wp-content/uploads/<SLUG>_II.docx + shared Section I/III; curl 200, no login; NET brokered |
| [x] | MS | https://medicaid.ms.gov/providers/administrative-code/ | 14 | Admin. Code Title 23 — 39 per-Part PDFs on one flat index (wp-content/uploads, dated filenames); curl 200, no login; entire-code PDF also linked |
| [x] | KS | https://portal.kmap-state-ks.us/PublicPage/Public/ProviderManuals | 15 | KMAP portal: 50 per-service FFS manuals behind Kendo dropdown (ContentID->rev-suffixed PDF); whole site OAM-gated, curl 302->obrar.cgi -- browser-only |
| [x] | NM | https://www.hca.nm.gov/providers/rules-nm-administrative-code/ | 16 | HCA/MAD Program Rules = NMAC 8.3xx per-part PDFs (~75 total) on SRCA rtssaas CDN; curl 200, no login; no standalone Lab rule |
| [x] | NE | https://rules.nebraska.gov/rules?agencyId=37&titleId=226 | 14 | Title 471 NAC on SoS rules portal (React SPA); ~43 per-chapter PDFs via /api/fileStorage/GetAsByteArray/chapter-pdfs/<blob>; curl 200 (HEAD 405), no login; no standalone Lab chapter |
| [x] | WV | https://bms.wv.gov/providers/policy-manuals | 16 | BMS ~40 numbered chapters (5xx per-service); per-chapter sub-pages → /media/<id>/download?inline PDFs; curl 200, no login; old dhhr.wv.gov/bms paths dead |
| [x] | ID | https://www.idmedicaid.com/Provider%20Guide/Provider%20Handbook.aspx | 15 | Gainwell SharePoint — 23 per-service Provider Guidelines PDFs at /Provider%20Guidelines/<Name>.pdf; curl 200, no login; pharmacy carved to PBM (idaho.fhsc.com) |
| [x] | HI | https://medquest.hawaii.gov/en/plans-providers/fee-for-service/provider-manual.html | 14 | Med-QUEST FFS Provider Manual — 21 per-chapter PDFs (PMChp##.pdf) on one flat index; curl 200, no login; mostly managed-care state so FFS manual is residual |
| [x] | NH | https://nhmmis.nh.gov/portals/wps/portal/BillingManuals | 16 | NH MMIS portal — Vol I + 30 Vol II per-type PDFs (WCM ?MOD=AJPERES UUIDs); curl 200, no login; no standalone Physician/DME/Pharmacy manual |
| [x] | ME | https://www.maine.gov/sos/rulemaking/agency-rules/mainecare-benefits-manual | 15 | MaineCare Benefits Manual (10-144 CMR Ch.101) on SOS site — ~55 Ch.II per-service sections, all DOCX (not PDF), revision-stamped filenames; curl 200, no login |
| [x] | MT | https://medicaidprovider.mt.gov/ | 15 | ~36 per-service manuals as HTML at /manuals/<slug> (no PDFs), enumerable via sitemap.xml; curl 200 w/ UA, no login; no standalone Lab manual |
| [x] | RI | https://eohhs.ri.gov/providers-partners/provider-manuals-guidelines/medicaid-provider-manual | 14 | EOHHS Drupal hub — ~28 per-type sub-pages; mixed versioned PDFs + HTML-only (Physician/Pharmacy/HomeHealth); NEMT brokered; curl 200, no login |
| [x] | DE | https://medicaidpublications.dhss.delaware.gov/docs/search/EntryId/36 | 14 | DMAP DNN/DMX repo (Gainwell) — 31 per-type Provider Policy Manual PDFs at ?Command=Core_Download&EntryId=<n>; curl 200, no login; no NEMT manual (managed-care brokered) |
| [x] | SD | https://dss.sd.gov/medicaid/providers/billingmanuals/ | 18 | DSS Billing & Policy Manual — ~100 per-chapter PDFs on one flat index (General/Professional/HCBS/Pharmacy/...); curl 200, no login |
| [x] | ND | https://www.hhs.nd.gov/healthcare/medicaid/provider/manuals-and-guidelines | 17 | ND HHS flat index, ~90 per-chapter PDFs at /sites/.../medicaid-policies/<slug>.pdf; DME + Pharmacy on sub-pages; curl 200, no login |
| [x] | AK | https://extranet-sp.dhss.alaska.gov/hcs/medicaidalaska/Provider/Sites/BillingManuals.html | 18 | ~45 per-service billing-manual PDFs at /Provider/Manuals/<Name>.pdf; curl 200, no login. manuals.medicaidalaska.com is NXDOMAIN — content moved to DHSS extranet. HCBS/PCS under DSDS, not here |
| [x] | VT | https://dvha.vermont.gov/providers/manuals | 15 | DVHA index ~25 supplement PDFs split vtmedicaid.com (curl 200) + dvha.vermont.gov (Incapsula 403 → browser); no standalone Physician/Lab manual; HCBS waivers under DAIL |
| [x] | WY | https://www.wyomingmedicaid.com/portal/Provider-Manuals-and-Bulletins | 15 | Acentra fiscal-agent portal: 3 claim-type monolithic PDFs (CMS-1500/Institutional/Dental, quarterly-versioned filenames) — per-service = #page= chapter anchors; curl 200, no login; Pharmacy carved to PBM, HCBS waivers on health.wyo.gov |
| [x] | DC | https://www.dc-medicaid.com/dcwebportal/nonsecure/billingManual | 17 | DHCF: ~15 per-type MMIS billing manuals (getDocument/<id>) + DCMR T.29 rulemakings on dhcf.dc.gov; dc-medicaid.com DNS SERVFAIL at crawl — browser-only, doc IDs from cache; NEMT brokered (MTM), no standalone Lab manual |
